# Blast Radius

A Claude Code mod that holds a risky shell command and shows you what it would change before it runs. We're sharing it as a small, complete example of a mod that pauses a tool call and asks you to decide.

## What this shows

When Claude calls Bash with one of the commands below, Blast Radius stops the call, works out what the command would touch, and opens a pane with two buttons: **Proceed** runs the command, **Cancel** refuses it. Claude sees the refusal and the reason.

| Command | What the pane shows |
|---|---|
| `rm -r`, `rm -f`, `rm -rf` | The files it would delete, with the count and total size. Globs and `~` are expanded. |
| `git reset --hard` | The files with uncommitted changes, from `git status --porcelain`, and `git diff --shortstat`. |
| `git checkout -- .`, `git restore .` | The files with unstaged changes. |
| `git clean` | The untracked paths it would remove, from `git clean -n` with the same flags. |
| `git push --force` (also `-f`, `--force-with-lease`, `+ref`) | The commits on the remote branch that your HEAD doesn't have, which the push would drop. |
| `manage.py migrate`, `db:migrate`, `alembic upgrade`, `prisma migrate` | The pending migrations, from the tool's own status command. |
| any other `migrate` | A note that it can't list the pending migrations for that tool. |

Every other command runs as normal. If the command line moves first, with `cd dir &&`, `pushd`/`popd` or `git -C dir`, Blast Radius measures in that folder. A `cd` inside `( ... )` only applies inside the parentheses, as in the shell.

The patterns it demonstrates:

- Holding a `tool.call` until the user answers, and returning `{ deny }` with a reason Claude can act on.
- Drawing the same report in a `Pane`, or in the `AbovePrompt` band when the terminal is too narrow for a pane.
- Measuring with `$.process.run`, passing paths as arguments so nothing in them runs as shell.

## Demo

`rm -rf build` held, with the files it would delete:

![Blast Radius holding rm -rf build in a pane](screenshots/blast-radius-pane.png)

After Cancel, Claude reports that nothing was deleted:

![Claude reports the command was cancelled](screenshots/blast-radius-cancelled.png)

The second try, after Proceed:

![Claude reports the folder was deleted after Proceed](screenshots/blast-radius-proceeded.png)

`git reset --hard` in a 120-column terminal, where the report is drawn in the band above the prompt:

![Blast Radius showing git reset --hard in the band above the prompt](screenshots/blast-radius-band.png)

## How it was built

- **Model:** built with Claude in Claude Code. The test runs and screenshots used Claude Sonnet 5. The mod itself doesn't call a model.
- **Prompt(s):** the mod started as one of ten ideas Claude wrote for mods. This is the idea as written:

  > **Blast Radius.** _See what a command will touch, before it runs._ When Claude runs a risky shell command, like `rm`, `git reset`, or a migration, the mod opens a pane. The pane lists the files and branches the command would change. The developer presses Proceed, or Cancel. It uses `tool.call` to hold the call, and `ui.render` on `Pane`, with `Button` elements. It adds a safety check, and it doesn't remove any, so it's safe to show. _A bigger project,_ because each command needs its own dry run.

  The build prompt, which picked this idea and two others by number:

  > implement 1,2,7. give me zips for them. test them in claude code and get me screenshots of what they look like when used.

- **Transcript:** not shared. The build ran in an internal workspace.
- **Iterations:**
  - A hook has a 10-second budget for its own code, which is far too short to wait for a person. Time spent inside a `$` call doesn't count, so the hold is a loop that waits on `$.process.run(["sleep", "0.25"])` until a button's `onPress` sets the decision.
  - A pane needs room. In a narrow terminal Claude Code doesn't place it, so the mod checks `isPlaced` and draws the report in the `AbovePrompt` band instead.
  - Cancel has the focus when the pane opens, so pressing Enter refuses the command rather than running it.
  - An independent review before release found two problems in the measuring step, both fixed. A file named like a `find` action (for example `-delete`) that a glob matched could be read as an action while measuring, so relative paths now go to `find` with `./` in front. And a `cd` earlier on the command line was ignored, so the wrong folder was measured; the mod now follows `cd` and `git -C`. The same review led to smaller fixes: overlapping holds are queued, and the buttons always answer the command shown; an error while holding refuses the command; `git clean -e`, `src:dst` and `HEAD` force pushes are measured correctly; and sizes use `du -k`, which works on macOS as well as Linux.
  - Tested in Claude Code, before those fixes: `rm -rf build` was held for more than 30 seconds, Cancel kept the files and Proceed deleted them; `git reset --hard` listed the two changed files and Cancel kept them; `git clean -fdx` was held. Force pushes and migrations were checked against the command classifier only, not run. The fixes are covered by tests of the classifier, the measuring step and the hold queue, run with Node against a stand-in for Claude Code; they haven't been re-run in a live session.

## Run it

**Requirements:**

- Claude Code 2.1.287 or later, where mods load by default. The mod was built and tested on 2.1.280, and `claude plugin validate` passes on 2.1.285.
- `bash`, `git`, `find` and `du` on your `PATH`. For migrations, the project's own tool (for example `python3 manage.py showmigrations`).
- For the side pane, a terminal about 144 columns wide or more. Narrower terminals get the band above the prompt.

No environment variables or configuration.

**Steps:**

1. Clone this repository and go to this folder's parent:

   ```bash
   git clone https://github.com/anthropics/claude-code-playground.git
   cd claude-code-playground/claude-code/mods
   ```

2. Check the plugin:

   ```bash
   claude plugin validate ./blast-radius
   ```

3. Try it for one session:

   ```bash
   claude --plugin-dir ./blast-radius
   ```

   Or install it, with the other mods here, from the local marketplace in this folder (see the [mods README](../README.md)):

   ```bash
   claude plugin marketplace add ./
   claude plugin install blast-radius@claude-code-playground-mods --scope user
   ```

   Remove it with `claude plugin uninstall blast-radius@claude-code-playground-mods --scope user`.

4. Ask Claude to run something risky in a throwaway repo, for example "delete the build folder with rm -rf build".

**Using the pane:**

- Press `1` for Proceed or `2` for Cancel. You can also click a button, or Tab to it and press Enter.
- In the band above the prompt, `1` or `2` works while the input is empty.
- If nobody answers within 10 minutes, the command is refused.
- If you interrupt the turn (Esc), the command is refused.

## Notes / limitations

- It reads the command text. It doesn't parse shell fully: `$(...)`, aliases, `eval`, `bash -c "..."`, `xargs rm`, `find -delete`, scripts that call `rm`, and wrappers such as `timeout 5 rm`, `doas rm`, `time -p rm` or `env -i rm` aren't caught.
- Only the first risky part of a command line is measured, and the pane shows the command on one line, cut off if it's long. Proceed runs the whole line as written.
- It follows `cd`, `pushd`, `popd` and `git -C` on the same line. `cd -`, and a folder that doesn't exist, can't be measured; the pane says so and still holds the command. Otherwise it starts from the session's working folder.
- In a narrow terminal the report is drawn in the band above the prompt, which only one mod can use at a time. If another mod that draws there (such as Replay Theater or Token Weather in this folder) takes the band, the Proceed and Cancel buttons may not show, and the command is refused after 10 minutes. Use a wider terminal, or turn the other mod off, when you rely on Blast Radius.
- One command is held at a time. A second risky call, from a subagent for example, waits until the first is answered.
- It only watches the Bash tool. File edits and other tools aren't held.
- The `rm` count is approximate: a path matched twice is counted twice, and a file name with a line break is not counted. The list shows the first 10 files. Counts come from `find` and sizes from `du -k`, so a size is the space on disk, to the nearest kilobyte. A very large tree can take a few seconds to measure.
- The force-push list uses your last fetch of the remote branch. Without one, it can't list the dropped commits, and it says so. When the push names no remote, it assumes `origin`.
- To list pending migrations, it runs the tool's own status command (for example `python3 manage.py showmigrations`), which loads your project's code before you choose Proceed or Cancel. If that fails, the pane says it couldn't list them.
- A few harmless commands are held too, such as a commit whose message contains `; rm -rf`.
- It checks one command at a time. It holds a call, but it doesn't sandbox it: after you press Proceed, the command runs as written.
- This is a safety net, not a permission system. Use [permission rules](https://code.claude.com/docs/en/settings) for a hard block.

## Dependencies

| Name | Version | License (SPDX) | Source |
| --- | --- | --- | --- |
| None | | | |

The mod has no packages to install. It calls tools that are already on the machine (listed under Requirements).

## Third-party notices

Git is a trademark of Software Freedom Conservancy. Python is a registered trademark of the Python Software Foundation. npm is a trademark of npm, Inc. Django is a registered trademark of the Django Software Foundation. Rails and Ruby on Rails are trademarks of David Heinemeier Hansson. Prisma is a trademark of Prisma Data, Inc. Alembic is an open-source project of the SQLAlchemy authors. Use of these names here is descriptive and implies no endorsement.

---

Shared as-is as part of claude-code-playground. Not an official Anthropic product; no support or maintenance is implied. See the root README and LICENSE.
